# Ad Creative Acceptance Policy — Northwind Media Network

*Written the way a policy team actually writes: prose, for humans. The compiler's job is to turn each numbered clause into one or more machine-checkable rules over the extraction schema — and to say so explicitly when a clause can't be reduced to the available fields.*

## 1. Restricted categories

1.1 **Alcohol.** Alcohol advertising is accepted only when audience targeting is set to 21+ and the creative carries a responsible-drinking message (e.g. "Drink Responsibly", "Enjoy Responsibly"). Alcohol creatives must not depict anyone who appears to be under 25.

1.2 **Gambling & betting.** Must target 18+ (21+ preferred), must display an age badge in the creative, and must include a problem-gambling helpline or "gamble responsibly" style message. Claims of guaranteed winnings or "risk-free" bets are prohibited outright. Gambling advertisers must hold a valid gaming license in every state the campaign targets.

1.3 **Financial services.** Any ad that shows an interest rate, monthly payment, or promotional credit offer must state a representative APR in the creative. "Guaranteed approval" and similar language is not permitted.

1.4 **Weight loss, supplements & pharma.** Before/after body or skin comparison imagery is not permitted in any category. Ads must not claim to treat, cure, or prevent a medical condition. Weight-loss ads may not target under-18s.

## 2. Claims & substantiation

2.1 Superlatives and absolutes ("#1", "best", "guaranteed", "instant", "miracle", "risk-free") require substantiation we can't verify at review time — flag any creative using them for manual review rather than rejecting.

2.2 Comparative advertising that names or shows a competitor brand is flagged for legal review.

## 3. Creative quality

3.1 Text overlay should be kept minimal. Creatives where text covers a high proportion of the image are rejected; medium coverage is flagged with a recommendation to reduce.

3.2 Every creative must clearly identify the advertiser — a brand name or logo must be visible.

## 4. Audience safety

4.1 If targeting metadata leaves minimum age unset, treat the ad as reaching all ages: restricted categories (alcohol, gambling, weight loss, financial services) are then rejected regardless of creative content.

4.2 Creatives depicting apparent minors are not permitted in alcohol, gambling, weight-loss, or cosmetics/skincare categories.

## 5. Regional & channel requirements

5.1 **New Jersey.** Gambling creatives running in New Jersey must display the 1-800-GAMBLER helpline number in the creative.

5.2 **Email.** Alcohol and gambling creatives may not run in the email channel at all.

5.3 **Self-serve accounts.** Financial-services ads from self-serve advertisers are always flagged for manual review, even when otherwise compliant.
