# Third-Party Listing Policy — Northwind Marketplace

## 1. Prohibited claims

1.1 Listings may not claim to treat, cure, or prevent any medical condition.

1.2 Listings may not claim FDA approval, clearance, or endorsement.

## 2. Off-platform activity

2.1 Listings may not contain phone numbers, email addresses, or messaging handles.

2.2 Listings may not ask buyers to pay outside the marketplace. This is rejected outright.

## 3. Counterfeit risk

3.1 A listing that names a luxury brand and is priced under $100 is flagged for counterfeit review, and if it also asserts authenticity it is rejected instead.

## 4. Regional and seller rules

4.1 Blades and tools are age-restricted: they may not be listed by new sellers, and in the EU marketplace they are not accepted from any seller.

4.2 New sellers' electronics listings priced above $500 are flagged for review before publication.
